# HR Plugin

A people operations plugin primarily designed for [Cowork](https://claude.com/product/cowork), Anthropic's agentic desktop application — though it also works in Claude Code. Helps with recruiting, onboarding, performance management, policy guidance, and compensation analysis. Works with any HR team — standalone with your input, supercharged when you connect your HRIS, ATS, and other tools.

## Installation

```bash
claude plugin marketplace add anthropics/knowledge-work-plugins
claude plugin install human-resources@knowledge-work-plugins
```

## Commands

Explicit workflows you invoke with a slash command:

| Command | Description |
|---|---|
| `/draft-offer` | Draft an offer letter with compensation details, start date, and terms |
| `/onboarding` | Generate an onboarding checklist and first-week plan for a new hire |
| `/performance-review` | Structure a performance review — self-assessment prompts, manager template, calibration prep |
| `/policy-lookup` | Find and explain company policies — PTO, benefits, expense, travel, remote work |
| `/comp-analysis` | Analyze compensation data — benchmarking, band placement, equity refresh modeling |
| `/people-report` | Generate headcount, attrition, diversity, or org health reports |

All commands work **standalone** (provide context and details) and get **supercharged** with MCP connectors.

## Skills

Domain knowledge Claude uses automatically when relevant:

| Skill | Description |
|---|---|
| `recruiting-pipeline` | Track and manage recruiting pipeline — source, screen, interview, offer stages |
| `employee-handbook` | Answer questions about company policies, benefits, and procedures |
| `compensation-benchmarking` | Benchmark compensation against market data — base, equity, total comp |
| `org-planning` | Headcount planning, org design, and team structure optimization |
| `people-analytics` | Analyze workforce data — attrition trends, engagement signals, diversity metrics |
| `interview-prep` | Create structured interview plans — competency-based questions, scorecards, debrief templates |

## Example Workflows

### Drafting an Offer

```
/draft-offer
```

Tell me the role, level, location, and comp details. Get a complete offer letter draft with terms, equity breakdown, and benefits summary.

### Onboarding a New Hire

```
/onboarding
```

Provide the new hire's name, role, team, and start date. Get a comprehensive onboarding checklist, first-week calendar, tool access list, and buddy assignment template.

### Preparing for Performance Reviews

```
/performance-review
```

Get templates for self-assessments, manager reviews, and calibration. I'll help structure feedback that's specific, actionable, and fair.

### Understanding Benefits

Just ask naturally:
```
What's our parental leave policy?
```

The `employee-handbook` skill triggers automatically and searches your connected knowledge base for the answer.

### Compensation Benchmarking

```
/comp-analysis
```

Upload comp data or describe your bands. Get market comparisons, band placement analysis, and recommendations for adjustments.

## Standalone + Supercharged

Every command and skill works without any integrations:

| What You Can Do | Standalone | Supercharged With |
|-----------------|------------|-------------------|
| Draft offers | Provide details manually | HRIS, ATS for auto-fill |
| Onboarding checklists | Describe your process | HRIS, Knowledge base for templates |
| Performance reviews | Manual input | HRIS for review history |
| Policy lookup | Paste handbook content | Knowledge base |
| Comp analysis | Upload CSV, describe bands | Compensation data MCP |
| People reports | Upload data | HRIS for live data |

## MCP Integrations

> If you see unfamiliar placeholders or need to check which tools are connected, see [CONNECTORS.md](CONNECTORS.md).

Connect your tools for a richer experience:

| Category | Examples | What It Enables |
|---|---|---|
| **HRIS** | Workday, BambooHR, Rippling | Employee data, org structure, PTO balances |
| **ATS** | Greenhouse, Lever, Ashby | Candidate pipeline, interview schedules, offer tracking |
| **Compensation** | Pave, Radford | Market benchmarks, comp band data |
| **Chat** | Slack, Teams | Team announcements, candidate coordination |
| **Calendar** | Google Calendar, Microsoft 365 | Interview scheduling, onboarding calendar |
| **Email** | Gmail, Microsoft 365 | Offer letters, candidate communications |

See [CONNECTORS.md](CONNECTORS.md) for the full list of supported integrations.

## Settings

Create a `settings.local.json` file to personalize:

- **Cowork**: Save it in any folder you've shared with Cowork (via the folder picker). The plugin finds it automatically.
- **Claude Code**: Save it at `human-resources/.claude/settings.local.json`.

```json
{
  "company": "Your Company",
  "headquarters": "City, State",
  "employeeCount": 500,
  "benefits": {
    "healthInsurance": "Provider Name",
    "pto": "Unlimited / X days",
    "parentalLeave": "X weeks"
  },
  "compensation": {
    "currency": "USD",
    "equityType": "RSU / Options",
    "vestingSchedule": "4 years, 1 year cliff"
  }
}
```

The plugin will ask you for this information interactively if it's not configured.
